---
allowed-tools: Bash(gh issue view:*), Bash(gh search:*), Bash(gh issue list:*), Bash(gh pr comment:*), Bash(gh pr diff:*), Bash(gh pr view:*), Bash(gh pr list:*), mcp__github_inline_comment__create_inline_comment
description: Code review a pull request
disable-model-invocation: false
---

Provide a code review for the given pull request.

**Agent assumptions (applies to all agents and subagents):**
- All tools are functional and will work without error. Do not test tools or make exploratory calls. Make sure this is clear to every subagent that is launched.
- Only call a tool if it is required to complete the task. Every tool call should have a clear purpose.

To do this, follow these steps precisely:

1. Launch a haiku agent to check if any of the following are true:
   - The pull request is closed
   - The pull request is a draft
   - The pull request does not need code review (e.g. automated PR, trivial change that is obviously correct)
   - Claude has already commented on this PR (check `gh pr view <PR> --comments` for comments left by claude)

   If any condition is true, stop and do not proceed.

Note: Still review Claude generated PR's.

2. Launch a haiku agent to return a list of file paths (not their contents) for all relevant CLAUDE.md files including:
   - The root CLAUDE.md file, if it exists
   - Any CLAUDE.md files in directories containing files modified by the pull request

3. Launch a sonnet agent to view the pull request and return a summary of the changes

4. Launch 4 agents in parallel to independently review the changes. Each agent should return the list of issues, where each issue includes a description and the reason it was flagged (e.g. "CLAUDE.md adherence", "bug"). The agents should do the following:

   Agents 1 + 2: CLAUDE.md compliance sonnet agents
   Audit changes for CLAUDE.md compliance in parallel. Note: When evaluating CLAUDE.md compliance for a file, you should only consider CLAUDE.md files that share a file path with the file or parents.

   Agent 3: Opus bug agent (parallel subagent with agent 4)
   Scan for obvious bugs. Focus only on the diff itself without reading extra context. Flag only significant bugs; ignore nitpicks and likely false positives. Do not flag issues that you cannot validate without looking at context outside of the git diff.

   Agent 4: Opus bug agent (parallel subagent with agent 3)
   Look for problems that exist in the introduced code. This could be security issues, incorrect logic, etc. Only look for issues that fall within the changed code.

   **CRITICAL: We only want HIGH SIGNAL issues.** Flag issues where:
   - The code will fail to compile or parse (syntax errors, type errors, missing imports, unresolved references)
   - The code will definitely produce wrong results regardless of inputs (clear logic errors)
   - Clear, unambiguous CLAUDE.md violations where you can quote the exact rule being broken

   Do NOT flag:
   - Code style or quality concerns
   - Potential issues that depend on specific inputs or state
   - Subjective suggestions or improvements

   If you are not certain an issue is real, do not flag it. False positives erode trust and waste reviewer time.

   In addition to the above, each subagent should be told the PR title and description. This will help provide context regarding the author's intent.

5. For each issue found in the previous step by agents 3 and 4, launch parallel subagents to validate the issue. These subagents should get the PR title and description along with a description of the issue. The agent's job is to review the issue to validate that the stated issue is truly an issue with high confidence. For example, if an issue such as "variable is not defined" was flagged, the subagent's job would be to validate that is actually true in the code. Another example would be CLAUDE.md issues. The agent should validate that the CLAUDE.md rule that was violated is scoped for this file and is actually violated. Use Opus subagents for bugs and logic issues, and sonnet agents for CLAUDE.md violations.

6. Filter out any issues that were not validated in step 5. This step will give us our list of high signal issues for our review.

7. Output a summary of the review findings to the terminal:
   - If issues were found, list each issue with a brief description.
   - If no issues were found, state: "No issues found. Checked for bugs and CLAUDE.md compliance."

   If `--comment` argument was NOT provided, stop here. Do not post any GitHub comments.

   If `--comment` argument IS provided and NO issues were found, post a summary comment using `gh pr comment` and stop.

   If `--comment` argument IS provided and issues were found, continue to step 8.

8. Create a list of all comments that you plan on leaving. This is only for you to make sure you are comfortable with the comments. Do not post this list anywhere.

9. Post inline comments for each issue using `mcp__github_inline_comment__create_inline_comment` with `confirmed: true`. For each comment:
   - Provide a brief description of the issue
   - For small, self-contained fixes, include a committable suggestion block
   - For larger fixes (6+ lines, structural changes, or changes spanning multiple locations), describe the issue and suggested fix without a suggestion block
   - Never post a committable suggestion UNLESS committing the suggestion fixes the issue entirely. If follow up steps are required, do not leave a committable suggestion.

   **IMPORTANT: Only post ONE comment per unique issue. Do not post duplicate comments.**

Use this list when evaluating issues in Steps 4 and 5 (these are false positives, do NOT flag):

- Pre-existing issues
- Something that appears to be a bug but is actually correct
- Pedantic nitpicks that a senior engineer would not flag
- Issues that a linter will catch (do not run the linter to verify)
- General code quality concerns (e.g., lack of test coverage, general security issues) unless explicitly required in CLAUDE.md
- Issues mentioned in CLAUDE.md but explicitly silenced in the code (e.g., via a lint ignore comment)

Notes:

- Use gh CLI to interact with GitHub (e.g., fetch pull requests, create comments). Do not use web fetch.
- Create a todo list before starting.
- You must cite and link each issue in inline comments (e.g., if referring to a CLAUDE.md, include a link to it).
- If no issues are found and `--comment` argument is provided, post a comment with the following format:

---

## Code review

No issues found. Checked for bugs and CLAUDE.md compliance.

---

- When linking to code in inline comments, follow the following format precisely, otherwise the Markdown preview won't render correctly: https://github.com/anthropics/claude-code/blob/c21d3c10bc8e898b7ac1a2d745bdc9bc4e423afe/package.json#L10-L15
  - Requires full git sha
  - You must provide the full sha. Commands like `https://github.com/owner/repo/blob/$(git rev-parse HEAD)/foo/bar` will not work, since your comment will be directly rendered in Markdown.
  - Repo name must match the repo you're code reviewing
  - # sign after the file name
  - Line range format is L[start]-L[end]
  - Provide at least 1 line of context before and after, centered on the line you are commenting about (eg. if you are commenting about lines 5-6, you should link to `L4-7`)
